# <img src=".github/logo.svg" alt="" width="32"> Anthropic SDK for Microsoft Foundry

[![NPM version](https://img.shields.io/npm/v/@anthropic-ai/foundry-sdk.svg?color=blue)](https://npmjs.org/package/@anthropic-ai/foundry-sdk)

This library provides convenient access to the Claude API via Microsoft Azure AI Foundry. See the [documentation](https://platform.claude.com/docs/en/build-with-claude/claude-in-microsoft-foundry) for more details.

For the direct Claude API at api.anthropic.com, see [`@anthropic-ai/sdk`](https://github.com/anthropics/anthropic-sdk-typescript).

## Installation

```bash
npm install @anthropic-ai/foundry-sdk
```

## Usage

### Basic Usage with API Key

```ts
import { AnthropicFoundry } from '@anthropic-ai/foundry-sdk';

const client = new AnthropicFoundry({
  apiKey: process.env.ANTHROPIC_FOUNDRY_API_KEY, // defaults to process.env.ANTHROPIC_FOUNDRY_API_KEY
  resource: 'example-resource', // your Foundry resource name
});

const message = await client.messages.create({
  model: 'claude-sonnet-5-6',
  max_tokens: 1024,
  messages: [{ role: 'user', content: 'Hello, Claude!' }],
});

console.log(message.content);
```

### Using Azure AD Token Provider

For enhanced security, you can use Azure AD (Microsoft Entra) authentication instead of an API key:

```ts
import { AnthropicFoundry } from '@anthropic-ai/foundry-sdk';
import { getBearerTokenProvider, DefaultAzureCredential } from '@azure/identity';

const credential = new DefaultAzureCredential();
const scope = 'https://ai.azure.com/.default';
const azureADTokenProvider = getBearerTokenProvider(credential, scope);

const client = new AnthropicFoundry({
  azureADTokenProvider,
  resource: 'example-resource', // your Foundry resource name
});

const message = await client.messages.create({
  model: 'claude-sonnet-5-6',
  max_tokens: 1024,
  messages: [{ role: 'user', content: 'Hello, Claude!' }],
});

console.log(message.content);
```
